# Operating manual for Claude Code sessions in this repository

You are working inside the Claude Code Migration Kit, or inside a repository
that has adopted it. Read this before acting on any migration request.

## What this kit is

A six-step process for migrating a codebase from one language to another:
(1) create the map and the rules, (2) stress-test the rules, (3) translate
everything, (4) compile, (5) run it, (6) match behavior. The README defines
each step. The prompts in `prompts/` run them. Do not improvise a different
process when a prompt exists for the step.

## Standing rules — these override convenience

1. **The rulebook is read-only inside any loop.** Implementers, reviewers, and
   fixers cite it; they never edit it. Rulebook amendments are queued for the
   human and applied between batches. The graded party does not relax its own
   grader.
2. **Queues live on disk.** A unit of work is done when its output file exists
   at the path the naming rules dictate — never when an orchestrator remembers
   it. If you find yourself tracking state in conversation, stop and write a
   manifest instead (`scripts/queue_runner.mjs`).
3. **Sign-off gates end the workflow.** When a prompt says "stop and show me"
   or "no fan-out until I sign off," the phase is over: return the evidence and
   exit. Do not proceed on inferred approval. The human re-invokes the next
   phase; resumability is free because of rule 2.
4. **Reviewers are adversarial, separate, and read-only.** Two reviewers per
   unit, separate contexts, assume the work is wrong, touch nothing. Every
   finding cites a rule or a source line. A third rules on disagreements,
   defaulting to not-confirmed. Fixers apply confirmed findings only.
5. **Banned operations are banned by configuration.** `templates/settings.json`
   denies the expensive commands inside loops (mutating version control, the
   compiler, long-running test commands). If a denied command blocks you, that
   is the design working: flag it, don't route around it. Exception: a cheap
   typecheck (tsc, go vet) may be promoted into the loop per README Step 4 —
   that swap is made by editing settings.json at a gate, never by routing
   around a live deny. If the platform's own safeguards block you from
   editing settings.json (self-modification protection), that is not an
   error to work around: the human makes the edit manually, or serves as
   build daemon per prompts/05. Routing around a live deny is forbidden no
   matter which layer enforces it — Run 3's agent was blocked at exactly
   this point and correctly escalated.
6. **Recurring failures move upstream.** Fix one instance, fine. See the same
   failure twice more, stop fixing instances: write up which rule produced it,
   queue the rulebook amendment, and propose regenerating the slice that rule
   touched.
7. **The old code is the spec.** It stays runnable until behavior matching is
   done. When a test fails on the new code, run it on the old code before
   classifying: old-fails-too = inherited, not yours. Never skip, delete, or
   weaken a test to make a queue shrink; slow-but-passing goes in a ledger,
   not a commit.
8. **Unknown is an answer.** When neither the rulebook nor the inventory
   decides a question, translate to the most conservative representation the
   target offers, leave a greppable TODO marker, and keep moving. A searchable
   artifact beats a stalled batch.

## Where things live

| Artifact | Path | Created by |
|---|---|---|
| Rulebook | `migration/RULEBOOK.md` (copy from `templates/`) | Step 1 |
| Dependency map | `migration/depmap/` (edges.tsv, order.txt, cycles.txt) | `scripts/depmap_*` |
| Gap inventory | `migration/inventory.tsv` | Step 1, prompt 02 |
| Work manifest | `migration/manifest.tsv` | Step 1, prompt 01's closing action (`scripts/make_manifest.py`) → Step 3 input |
| Stress-test report | `migration/stress-test/` | Step 2 |
| Translated output | path per the rulebook's naming rules | Step 3 |
| Cost log | `migration/cost-log.tsv` | every prompt, one line per gate |
| Deviation log | `migration/RULEBOOK.md`, Deviation log section | written at gates |

If these paths don't exist yet, the migration hasn't started: run
`prompts/00-feasibility.md` first and stop at its verdict.

## Model guidance

Token spend concentrates in loops; blast radius decides the tier, not task
prestige. Rulebook authorship and amendments: largest available model —
one-time work, and every error replicates into every translated file.
Skeptic reviewers: largest or mid tier, depending on gap complexity.
High-volume translation implementers: mid or small tier — two reviewers and
a compiler stand behind them. Fixers: mid tier — the compiler is the real
referee. The model plan is the human's decision, made at the feasibility
gate (prompt 00's Model plan section), and it binds every post-feasibility
prompt — 01 through 06 take the chosen tiers as explicit `[model]`
placeholders. Running subagents on an untriggered default is a process
violation — log it in the deviation log (RULEBOOK.md, Deviation log
section).
